# Build for Claude
Source: https://claude.com/docs/build/overview

Build a plugin people use inside Claude: an MCP connector to your product, skills for your workflows, optional MCP Apps UI, and a listing in the directory.

To bring your product or workflow into Claude, you build a [plugin](/docs/plugins/build): a package people add once and then use on claude.ai, in the desktop and mobile apps, in Cowork, and in Claude Code. A plugin packages whatever your integration needs, in any combination, and a plugin with only one of these pieces is complete:

* **[An MCP connector](/docs/connectors/building/index)**: include one when Claude needs to reach your product or data. It points at an MCP server that you build and host
* **[Skills](/docs/skills/how-to)**: include them to teach Claude your workflows, such as the sequence of steps, the defaults, and what good output looks like
* **[An MCP App](/docs/connectors/building/mcp-apps/getting-started)**: include one when you want the connector to show interactive UI in the conversation
* **Commands and agents**: include named actions, or specialists Claude can delegate to, which [Plugin structure and testing](/docs/plugins/build) covers

When the plugin is ready, you can [submit it](/docs/directory/publish) to Anthropic's directory at [claude.ai/directory](https://claude.ai/directory), the catalog inside Claude where people find and add plugins and connectors, so that people on Free, Pro, Max, Ultra, Team, and Enterprise plans can add it on claude.ai. Anthropic checks each submission before it's listed, and there's no partner program to apply to first.

## Choose a starting page

> [card] [Build a plugin](/docs/plugins/build)
>
> Lay out the plugin folder and manifest, write the skills, reference your MCP server, and test the plugin in Claude.

> [card] [Write skills](/docs/skills/how-to)
>
> Teach Claude your workflows: the SKILL.md frontmatter, the instructions, reference files, and scripts.

> [card] [Build an MCP server](/docs/connectors/building/index)
>
> Give the plugin access to your product or data: implement the server, set up authentication for Claude's clients, and test it.

> [card] [Add interactive UI](/docs/connectors/building/mcp-apps/getting-started)
>
> Have your MCP server show interactive components in the conversation with MCP Apps. Optional.

> [card] [Submit your plugin or MCP server](/docs/directory/publish)
>
> List it in Anthropic's directory so anyone can add it: who can submit, what review involves, and the developer portal steps. Submit your MCP server as a connector too, even when your plugin references it.

> [!NOTE]
>
> * If you want to connect a tool or install a plugin for yourself, see the [Customize](/docs/extend/overview) tab
> * If you're not sure whether your plugin needs an MCP server at all, see [Decide what to include in your plugin](/docs/connectors/building/what-to-build)
> * If you're distributing only inside your organization, see [Roll out a plugin to your whole organization](/docs/plugins/org-rollout)
> * If you're building only for Claude Code's terminal and IDE users, see the [Claude Code plugin docs](https://code.claude.com/docs/en/plugins/create), which cover what that surface alone supports

## Steps to build and publish a plugin

Building and publishing a plugin follows these steps in order:

1. **Lay out the plugin**: create the folder and manifest and reference any MCP server it uses. Start with [Build your first plugin](/docs/plugins/quickstart) if you haven't made one before, or [Plugin structure and testing](/docs/plugins/build) for the full layout. Chat, Cowork, and Claude Code each load different parts of a plugin, so check [Plugin feature support across platforms](/docs/plugins/platform-support) before you commit to a design.
2. **Write the skills**: teach Claude your workflows in `SKILL.md` files inside the plugin. [Create a skill](/docs/skills/how-to) covers the frontmatter, the instructions, reference files, and scripts
3. **Build the MCP server**: if the plugin needs to reach your product or data, implement the server, get authentication right for Claude's clients, and test it against Claude. Start with [Build an MCP server for Claude](/docs/connectors/building/index), or with [Build your first MCP server for Claude](/docs/connectors/building/quickstart) if you haven't written one before. A local server can also be packaged as a [desktop extension](/docs/connectors/building/mcpb).
4. **Add interactive UI**: if you want your server to show interactive components in the conversation, build them with [MCP Apps](/docs/connectors/building/mcp-apps/getting-started). This step is optional.
5. **Test it**: try the plugin in Claude before you publish it. [Test the plugin on each surface](/docs/plugins/build#test-the-plugin-on-each-surface) covers claude.ai, Cowork, and Claude Code, and [Test your MCP server](/docs/connectors/building/testing) covers adding your server as a custom connector
6. **Publish**: submit the plugin to the directory, submit its MCP server as a connector, and maintain the listing. Start with [Publish to the directory](/docs/directory/publish).
7. **Measure**: after people have it, [see whether they use it](#measure-usage-of-what-you-built).

### Tools that help you build and check a plugin

Most of the tooling for building and checking a plugin lives in [Claude Code](https://code.claude.com/docs/en/overview), Anthropic's command-line coding tool. You don't need it to use plugins, but you'll want it to build one: it validates your plugin folder, runs evals, and loads a plugin from a local folder so you can try it before you push. If you don't have it yet, [install Claude Code](https://code.claude.com/docs/en/setup) first. These are the tools to know:

* **[`claude plugin validate`](https://code.claude.com/docs/en/plugins/cli-reference#plugin-validate)**: run in your terminal to check the manifest and component files before you push
* **[`claude --plugin-dir`](https://code.claude.com/docs/en/plugins/create#load-a-directory-or-archive-for-one-session)**: start Claude Code with your plugin loaded from a local folder, so you can try its skills and commands before it's in a repository
* **[`claude plugin eval`](https://code.claude.com/docs/en/plugin-evals)**: run eval cases you write and compare Claude's results with and without your plugin. Each run is a real model call that counts against your plan's usage or your API bill
* **[`/skill-doctor`](https://code.claude.com/docs/en/skills#find-unused-skills)**: in a Claude Code session, see what each installed skill costs in context and how often Claude has invoked it
* **[`skill-creator`](/docs/skills/how-to#measure-whether-the-skill-improves-the-output)**: a skill from Anthropic that drafts a skill with you and runs it on test prompts; available in claude.ai and Claude Code
* **[`plugin-dev`](https://github.com/anthropics/claude-plugins-official/tree/main/plugins/plugin-dev)** and **[`mcp-server-dev`](https://github.com/anthropics/claude-plugins-official/tree/main/plugins/mcp-server-dev)**: plugins Anthropic publishes for Claude Code whose skills walk Claude through building a plugin or an MCP server with you

## Measure usage of what you built

Usage figures for a directory listing are in the developer portal, and figures for a plugin you distribute yourself or inside your organization are in Claude Code or on the plugin's page in claude.ai. Each of these pages covers one case:

* **A plugin listed in the directory**: [How a published plugin is used](/docs/connectors/building/after-publishing#track-published-plugin-usage) covers installs, versions, how often each skill and MCP server runs, and error rates
* **A connector listed in the directory**: [Manage your directory listing](/docs/connectors/building/managing-your-listing#server-health-and-usage-metrics) covers the dashboard's server health, usage by product and by tool, and error breakdown
* **A plugin you rolled out to your organization's Claude Code users**: [Measure and evaluate plugins](https://code.claude.com/docs/en/plugins/measure) covers what a plugin costs in context, whether it's used, and the OpenTelemetry events that answer organization-wide questions
* **A plugin or skill used inside your organization on claude.ai**: [How a plugin is used in your organization](/docs/plugins/overview#track-plugin-usage-in-your-organization) covers the adoption and activity figures on a plugin's page in claude.ai

## Next steps

* [Build your first plugin](/docs/plugins/quickstart): build a small example plugin, test it, and push it to GitHub, ready to submit your own
* [Plugin structure and testing](/docs/plugins/build): the folder layout, manifest, skills, MCP server reference, and testing
* [Build an MCP server for Claude](/docs/connectors/building/index): implement the server, authentication, and testing against Claude
* [Decide what to include in your plugin](/docs/connectors/building/what-to-build): decide whether your plugin needs an MCP server, commands, agents, or UI